# Claude Code Security Reviewer

> [!NOTE]
> We recommend using the [Claude Security plugin's GitHub Action](https://code.claude.com/docs/en/claude-security#scan-pull-requests-in-github-actions) instead of this action.

An AI-powered security review GitHub Action using Claude to analyze code changes for security vulnerabilities. This action provides intelligent, context-aware security analysis for pull requests using Anthropic's Claude Code tool for deep semantic security analysis. See our blog post [here](https://www.anthropic.com/news/automate-security-reviews-with-claude-code) for more details.

## Features

- **AI-Powered Analysis**: Uses Claude's advanced reasoning to detect security vulnerabilities with deep semantic understanding
- **Diff-Aware Scanning**: For PRs, only analyzes changed files
- **PR Comments**: Automatically comments on PRs with security findings
- **Contextual Understanding**: Goes beyond pattern matching to understand code semantics
- **Language Agnostic**: Works with any programming language
- **False Positive Filtering**: Advanced filtering to reduce noise and focus on real vulnerabilities

## Quick Start

Add this to your repository's `.github/workflows/security.yml`:

```yaml
name: Security Review

permissions:
  pull-requests: write  # Needed for leaving PR comments
  contents: read

on:
  pull_request:

jobs:
  security:
    runs-on: ubuntu-latest
    steps:
      - uses: actions/checkout@v4
        with:
          ref: ${{ github.event.pull_request.head.sha || github.sha }}
          fetch-depth: 2
      
      - uses: anthropics/claude-code-security-review@main
        with:
          comment-pr: true
          claude-api-key: ${{ secrets.CLAUDE_API_KEY }}
```

## Security Considerations

This action is not hardened against prompt injection attacks and should only be used to review trusted PRs. We recommend [configuring your repository](https://docs.github.com/en/repositories/managing-your-repositorys-settings-and-features/enabling-features-for-your-repository/managing-github-actions-settings-for-a-repository#controlling-changes-from-forks-to-workflows-in-public-repositories) to use the "Require approval for all external contributors" option to ensure workflows only run after a maintainer has reviewed the PR.

## Configuration Options

### Action Inputs

| Input | Description | Default | Required |
|-------|-------------|---------|----------|
| `claude-api-key` | Anthropic Claude API key for security analysis. <br>*Note*: This API key needs to be enabled for both the Claude API and Claude Code usage. | None | Yes |
| `comment-pr` | Whether to comment on PRs with findings | `true` | No |
| `upload-results` | Whether to upload results as artifacts | `true` | No |
| `exclude-directories` | Comma-separated list of directories to exclude from scanning | None | No |
| `claude-model` | Claude [model name](https://docs.anthropic.com/en/docs/about-claude/models/overview#model-names) to use. Defaults to Opus 5.6. | `claude-opus-5-6` | No |
| `claudecode-timeout` | Timeout for ClaudeCode analysis in minutes | `20` | No |
| `run-every-commit` | Run ClaudeCode on every commit (skips cache check). Warning: May increase false positives on PRs with many commits. | `false` | No |
| `false-positive-filtering-instructions` | Path to custom false positive filtering instructions text file | None | No |
| `custom-security-scan-instructions` | Path to custom security scan instructions text file to append to audit prompt | None | No |

### Action Outputs

| Output | Description |
|--------|-------------|
| `findings-count` | Total number of security findings |
| `results-file` | Path to the results JSON file |

## How It Works

### Architecture

```
claudecode/
├── github_action_audit.py  # Main audit script for GitHub Actions
├── prompts.py              # Security audit prompt templates
├── findings_filter.py      # False positive filtering logic
├── claude_api_client.py    # Claude API client for false positive filtering
├── json_parser.py          # Robust JSON parsing utilities
├── requirements.txt        # Python dependencies
├── test_*.py               # Test suites
└── evals/                  # Eval tooling to test CC on arbitrary PRs
```

### Workflow

1. **PR Analysis**: When a pull request is opened, Claude analyzes the diff to understand what changed
2. **Contextual Review**: Claude examines the code changes in context, understanding the purpose and potential security implications
3. **Finding Generation**: Security issues are identified with detailed explanations, severity ratings, and remediation guidance
4. **False Positive Filtering**: Advanced filtering removes low-impact or false positive prone findings to reduce noise
5. **PR Comments**: Findings are posted as review comments on the specific lines of code

## Security Analysis Capabilities

### Types of Vulnerabilities Detected

- **Injection Attacks**: SQL injection, command injection, LDAP injection, XPath injection, NoSQL injection, XXE
- **Authentication & Authorization**: Broken authentication, privilege escalation, insecure direct object references, bypass logic, session flaws
- **Data Exposure**: Hardcoded secrets, sensitive data logging, information disclosure, PII handling violations
- **Cryptographic Issues**: Weak algorithms, improper key management, insecure random number generation
- **Input Validation**: Missing validation, improper sanitization, buffer overflows
- **Business Logic Flaws**: Race conditions, time-of-check-time-of-use (TOCTOU) issues
- **Configuration Security**: Insecure defaults, missing security headers, permissive CORS
- **Supply Chain**: Vulnerable dependencies, typosquatting risks
- **Code Execution**: RCE via deserialization, pickle injection, eval injection
- **Cross-Site Scripting (XSS)**: Reflected, stored, and DOM-based XSS

### False Positive Filtering

The tool automatically excludes a variety of low-impact and false positive prone findings to focus on high-impact vulnerabilities:
- Denial of Service vulnerabilities
- Rate limiting concerns
- Memory/CPU exhaustion issues
- Generic input validation without proven impact
- Open redirect vulnerabilities

The false positive filtering can also be tuned as needed for a given project's security goals.

### Benefits Over Traditional SAST

- **Contextual Understanding**: Understands code semantics and intent, not just patterns
- **Lower False Positives**: AI-powered analysis reduces noise by understanding when code is actually vulnerable
- **Detailed Explanations**: Provides clear explanations of why something is a vulnerability and how to fix it
- **Adaptive Learning**: Can be customized with organization-specific security requirements

## Installation & Setup

### GitHub Actions

Follow the Quick Start guide above. The action handles all dependencies automatically.

### Local Development

To run the security scanner locally against a specific PR, see the [evaluation framework documentation](claudecode/evals/README.md).

<a id="security-review-slash-command"></a>

## Claude Code Integration: /security-review Command 

By default, Claude Code ships a `/security-review` [slash command](https://docs.anthropic.com/en/docs/claude-code/slash-commands) that provides the same security analysis capabilities as the GitHub Action workflow, but integrated directly into your Claude Code development environment. To use this, simply run `/security-review` to perform a comprehensive security review of all pending changes.

### Customizing the Command

The default `/security-review` command is designed to work well in most cases, but it can also be customized based on your specific security needs. To do so: 

1. Copy the [`security-review.md`](https://github.com/anthropics/claude-code-security-review/blob/main/.claude/commands/security-review.md?plain=1) file from this repository to your project's `.claude/commands/` folder. 
2. Edit `security-review.md` to customize the security analysis. For example, you could add additional organization-specific directions to the false positive filtering instructions. 

## Custom Scanning Configuration

It is also possible to configure custom scanning and false positive filtering instructions, see the [`docs/`](docs/) folder for more details.  

## Testing

Run the test suite to validate functionality:

```bash
cd claude-code-security-review
# Run all tests
pytest claudecode -v
```

## Support

For issues or questions:
- Open an issue in this repository
- Check the [GitHub Actions logs](https://docs.github.com/en/actions/monitoring-and-troubleshooting-workflows/viewing-workflow-run-history) for debugging information

## License

MIT License - see [LICENSE](LICENSE) file for details.
